Latency Optimization on the Claude APIFind the fastest agent configuration that still meets your accuracy bar by testing each of the Claude API's latency levers on a real eval. | Agent PatternsEvals | Ben Lehrburger Owen Zhang | Nov 2026 |
Dreaming with a dynamic workflowBuild a small working dream for your agents. A Managed Agents dynamic workflow reads finished sessions, distills them into a wiki-style memory store that future sessions mount read-only, and can run every night from cron. | Claude Managed AgentsAgent Patterns | Brad Abrams | Nov 2026 |
Review your agents' sessions for security issues with ClaudeBuild a review system for finished agent sessions. It turns Managed Agents sessions, Messages API logs or Agent SDK logs into transcripts, flags what looks off in code, has Claude review each session in a Managed Agents dynamic workflow, and returns a ranked report with quoted evidence. | Claude Managed AgentsCybersecurityAgent Patterns | Brad Abrams | Oct 2026 |
Trace Claude API requests and Managed Agents sessions with OpenTelemetryRead the OpenTelemetry spans the Python SDK emits for Messages API requests, streams, tool-runner loops, and Managed Agents sessions, attribute by attribute. Then export to an OTLP backend and add a Console destination so the API's server-side spans join the same trace. | ObservabilityClaude Managed Agents | CJ Avilla | Oct 2026 |
Multi-agent teams under latency pressure and budgetsStarter code for a lead-and-helpers agent team with a shared wall-clock and two ways to make time matter, either a time-matters sentence or a latency budget on the clock line. | Agent PatternsTools | Eric Loreaux | Sep 2026 |
Build a scheduled repository reviewerBuild a scheduled, read-only review agent that resumes its session and returns schema-validated verdicts linking each review to the last. | Claude Agent SDKAgent Patterns | Cody Anthony | Aug 2026 |
Manage your organization with the Admin APIInvite users, create workspaces, audit API keys, provision service accounts, and read rate limits with client.beta.organization in the Python SDK. | Observability | CJ Avilla | Aug 2026 |
Content policy enforcement with ClaudeCompile a written content policy into deterministic JSON rules, extract typed fields from text and images, and produce auditable verdicts from a rule engine that never calls a model. | Agent PatternsToolsMultimodal | Aravind Singirikonda | Aug 2026 |
Cost Optimization on the Claude APIAn eval-driven guide to running agents on frontier models at production cost, applying the Claude API's cost levers one at a time. | Agent PatternsEvals | Ben Lehrburger | Aug 2026 |
Advisor: let a working agent consult a stronger model mid-turnAdd an advisor entry to a Managed Agents roster so a mid-tier working model can consult a more capable model inside a turn, read each consultation off the event stream, price it from the advisor thread's usage, and handle the redacted delivery arm. | Claude Managed AgentsAgent Patterns | CJ Avilla | Jul 2026 |
Budgets: cap what a session can spendSet an enforced list-cost budget on a Managed Agents session, watch spend accumulate through session.usage events, catch the budget_reached pause, and raise, lower, or remove the cap with sessions.update. | Claude Managed AgentsObservability | CJ Avilla | Jul 2026 |
Skills: pick up a repo's .claude/skills automaticallyMount a GitHub repository so its root .claude/skills directory is discovered at session start and injected into the agent, watch the read-then-follow protocol when a request matches a skill description, and learn the layout and lifecycle rules. | Claude Managed AgentsSkills | CJ Avilla | Jul 2026 |
Data residency: pin an agent's inference geographyPin a Managed Agents agent to US-region inference with model.inference_geo, confirm the pin on a session, work with the workspace allowed_inference_geos policy, and override the geography for a single session with agent_with_overrides. | Claude Managed AgentsTools | CJ Avilla | Jul 2026 |
Orchestrate subagents at scale with dynamic workflowsTrigger a dynamic workflow from the Agent SDK to fact-check a report against source documents with parallel verifier and skeptic subagents. | Claude Agent SDKAgent Patterns | Preston Tuggle Jimmy Chan | Jul 2026 |
Multiagent: watch a curriculum team work in real timeStream a coordinator and its subagents live with per-thread event deltas, seed the session with initial_events, set model effort per agent, and update agents without the version round trip. | Claude Managed AgentsObservability | CJ Avilla | Jul 2026 |
Orchestrator pattern: big models for planning, small models for executionTwo-model team economics via the multiagent config — a frontier orchestrator plans and synthesizes while cheap search workers do the token-heavy web reading in parallel threads, compared against a rigor-matched solo-frontier control with real bills. Covers per-thread usage.list_cost metering, cost attribution, and a session budget as the fan-out guardrail. | Claude Managed Agents | Brad Abrams | Jul 2026 |
Reproduce Claude's agentic search benchmark scores in the Messages APIBuild a Messages API harness that reproduces published DeepSearchQA and BrowseComp scores, using programmatic tool calling, server-side compaction, and task budgets. | EvalsTools | Mengting Li | Jun 2026 |
Fraud Review Agent with MongoDB Atlas and Claude Managed AgentsBring MongoDB Atlas to a Claude Managed Agent as its retrieval engine, graph store, and system of record — three credential-safe ways to connect, the four retrieval patterns (vector, full-text, reciprocal rank fusion, $graphLookup) as liftable building blocks, and a human-in-the-loop fraud-review agent that records decisions and an append-only audit trail in the same cluster. | Claude Managed AgentsRAG & RetrievalIntegrationsTools | Mohammad Daoud Farooqi | Jun 2026 |
Classifier fallback and billing for Claude Fable 5Detect safety classifier blocks on Fable 5 and fall back to Opus 4.8 with server-side or SDK-based client-side fallback, including streaming behavior and the new billing changes. | Responses | Alexander Bricken Mahesh Murag Mikaela Grace | Jun 2026 |
Async multi-agent orchestrationTwo async multi-agent patterns — a fixed N-agent team with peer messaging through a shared hub, and dynamically spawned async subagents — reduced to their bare messaging and lifecycle mechanics. | Agent Patterns | Paul Chen | Jun 2026 |
Hosting your agentDeploy the research agent from notebook 00 through three tiers of operational maturity (Docker, Modal, Kubernetes) with the same container image and HTTP interface at every tier. | Claude Agent SDK | Kevin Tang Anav Sharma | May 2026 |
Multiagent: coordinate a specialist teamHeterogeneous team via the multiagent coordinator config — a coordinator runs three specialists (web-search researcher, file-reading librarian, rules-based pricer) with scoped toolsets to assemble a sales proposal, plus an advisor entry the coordinator consults before writing. Covers the multiagent field, the thread_created / thread_message_received event types, and per-role tool scoping. | Claude Managed AgentsTools | Mark Nowicki | May 2026 |
Outcomes: agents that verify their own workBuild a grade-and-revise loop with Outcomes: a writer drafts a cited research brief, a stateless grader fetches every URL and checks every quote against a rubric, and feedback drives revisions until the brief passes. Covers user.define_outcome, the span.outcome_evaluation_* events, and how to write a rubric the grader can act on. | Claude Managed AgentsEvals | Mark Nowicki Gagan Bhat | May 2026 |
Build agents that remember your usersGive your Claude Managed Agents a Memory store so they learn and remember your users' preferences across multiple interactions. | Claude Managed AgentsTools | Gagan Bhat | Apr 2026 |
The vulnerability detection agentBuild a vulnerability-discovery agent with the Claude Agent SDK that threat-models a C target, hunts memory-safety bugs with built-in file tools, and triages findings into a structured report. | Claude Agent SDKCybersecurity | Eugene Yan | Apr 2026 |
Build an SRE incident response agent with Claude Managed AgentsWire Claude into your on-call flow: when an alert fires, the agent reads logs and runbooks, pinpoints the root cause, opens a fix PR, and waits for your approval before merging. | Claude Managed AgentsObservability | Gagan Bhat | Apr 2026 |
Build a data analyst agent with Claude Managed AgentsBuild an analyst that turns a CSV into a narrative HTML report with interactive charts, using a sandboxed environment and file mounting. | Claude Managed AgentsTools | Charmaine Lee Jess Yan | Apr 2026 |
Build a Slack data analyst bot with Claude Managed AgentsMention the bot with a CSV to get an analysis report in-thread, with multi-turn follow-ups on the same session. | Claude Managed AgentsIntegrations | Charmaine Lee | Apr 2026 |
Managed Agents tutorial: iterate on a failing test suiteEntry-point tutorial for the Claude Managed Agents API. Walks through agent / environment / session creation, file mounts, and the streaming event loop by getting an agent to fix three planted bugs in a calc.py package. | Claude Managed AgentsTools | Paul Yang | Apr 2026 |
Managed Agents tutorial: production setupEnd-to-end production story for Managed Agents — vault-backed MCP credentials, the session.status_idled webhook pattern for human-in-the-loop without long-lived connections, the session.budget_reached webhook, inference_geo pinning for residency, and the resource lifecycle CRUD verbs. | Claude Managed AgentsIntegrations | Paul Yang | Apr 2026 |
Managed Agents tutorial: prompt versioning and rollbackServer-side prompt versioning — create v1, evaluate against a labelled test set, ship v2, detect a regression, roll back by pinning sessions to version 1. Covers agents.update, version pinning on sessions.create, and where the review gate moves when prompts are not code. | Claude Managed AgentsEvals | Mark Nowicki | Apr 2026 |
Threat intelligence enrichment agentBuild an agent that autonomously investigates IOCs by querying multiple threat intel sources, cross-referencing findings, mapping to MITRE ATT&CK, and producing structured reports for SIEM and SOAR integration. | ToolsAgent PatternsCybersecurity | Jannet Park | Apr 2026 |
Building a session browserList, read, rename, tag, and fork Agent SDK sessions on disk to build a conversation history sidebar without writing a transcript parser. | Claude Agent SDKAgent Patterns | Qing Wang | Mar 2026 |
Knowledge graph construction with ClaudeBuild knowledge graphs from unstructured text using Claude for entity extraction, relation mining, deduplication, and multi-hop graph querying. | RAG & RetrievalTools | Anthropic | Mar 2026 |
Context engineering: memory, compaction, and tool clearingCompare context engineering strategies for long-running agents and learn when each applies, what it costs, and how they compose. | ToolsAgent Patterns | Isabella He | Mar 2026 |
Migrating from the OpenAI Agents SDKPort an OpenAI Agents SDK app to the Claude Agent SDK, mapping each primitive (tools, guardrails, sessions, handoffs) through a single expense-approval agent example. | Claude Agent SDKAgent Patterns | Preston Tuggle | Mar 2026 |
The site reliability agentBuild an incident response agent with read-write MCP tools for autonomous diagnosis, remediation, and post-mortem documentation. | Claude Agent SDKAgent Patterns | Ben Lehrburger Isabella He | Feb 2026 |
Session memory compactionManage long-running Claude conversations with instant session memory compaction using background threading and prompt caching. | Agent PatternsResponses | Joe Shamon | Jan 2026 |
Programmatic tool calling (PTC)Reduce latency and token consumption by letting Claude write code that calls tools programmatically in the code execution environment. | Tools | Pedram Navid | Nov 2025 |
Tool search with embeddingsScale Claude applications to thousands of tools using semantic embeddings for dynamic tool discovery. | ToolsRAG & Retrieval | Henry Keetay | Nov 2025 |
Automatic context compactionManage context limits in long-running agentic workflows by automatically compressing conversation history. | ToolsAgent Patterns | Pedram Navid | Nov 2025 |
Low latency voice assistant with ElevenLabsBuild a low-latency voice assistant using ElevenLabs for speech-to-text and text-to-speech combined with Claude. | Integrations | Adriaan Engelbrecht | Nov 2025 |
Giving Claude a zoom tool for reading fine image detailGive Claude a zoom tool that crops a region and magnifies it for detailed analysis of charts, documents, and diagrams. | MultimodalTools | Nadine Yasser Brad Abrams | Nov 2025 |
Prompting for frontend aestheticsGuide to prompting Claude for distinctive, polished frontend designs avoiding generic aesthetics. | ResponsesSkills | Prithvi Rajasekaran | Oct 2025 |
Claude Skills for financial applicationsBuild financial dashboards and portfolio analytics using Claude's Excel, PowerPoint, PDF skills. | Skills | Alex Notov | Oct 2025 |
Building custom Skills for ClaudeCreate, deploy, and manage custom skills extending Claude with specialized organizational workflows. | Skills | Alex Notov | Oct 2025 |
Introduction to Claude SkillsCreate documents, analyze data, automate workflows with Claude's Excel, PowerPoint, PDF skills. | Skills | Alex Notov | Oct 2025 |
The one-liner research agentBuild a research agent using Claude Code SDK with WebSearch for autonomous research. | Claude Agent SDKAgent Patterns | Rodrigo Olivares Jiri De Jonghe | Sep 2025 |
The chief of staff agentBuild multi-agent systems with subagents, hooks, output styles, and plan mode features. | Claude Agent SDKAgent Patterns | Rodrigo Olivares Jiri De Jonghe | Sep 2025 |
The observability agentConnect agents to external systems via MCP servers for GitHub monitoring and CI workflows. | Claude Agent SDKAgent Patterns | Rodrigo Olivares Jiri De Jonghe | Sep 2025 |
Tool evaluationRun parallel agent evaluations on tools independently from evaluation task files. | Evals | Anthropic | Sep 2025 |
Usage & cost Admin API cookbookProgrammatically access and analyze your Claude API usage and cost data via Admin API. | Observability | Anthropic | Aug 2025 |
Memory & context management with ClaudeBuild AI agents with persistent memory using Claude's memory tool and context editing. | ToolsAgent Patterns | Alex Notov | May 2025 |
Speculative prompt cachingReduce time-to-first-token by warming cache speculatively while users formulate their queries. | Responses | Anthropic | May 2025 |
Encouraging parallel tool calls with a batch toolUse a batch tool meta-pattern to encourage Claude to make parallel tool calls in a single turn. | Tools | Anthropic | Mar 2025 |
Extended thinkingUse Claude's extended thinking for transparent step-by-step reasoning with budget management. | Thinking | Alex Albert | Feb 2025 |
Extended thinking with tool useCombine extended thinking with tools for transparent reasoning during multi-step workflows. | ThinkingTools | Alex Albert | Feb 2025 |
Basic workflowsThree simple multi-LLM workflow patterns trading cost or latency for improved performance. | Agent Patterns | Anthropic | Dec 2024 |
Evaluator optimizerWorkflow pattern using one LLM for generation and another for evaluation feedback loop. | Agent PatternsEvals | Anthropic | Dec 2024 |
Orchestrator workersCentral LLM dynamically delegates tasks to worker LLMs and synthesizes their combined results. | Agent Patterns | Anthropic | Dec 2024 |
Batch processing with Message Batches APIProcess large volumes of Claude requests asynchronously with 50% cost reduction using batches. | Responses | Alex Albert | Oct 2024 |
Text to SQL with ClaudeConvert natural language queries to SQL using RAG, chain-of-thought, and self-improvement techniques. | RAG & Retrieval | Mahesh Murag | Sep 2024 |
Enhancing RAG with contextual retrievalImprove RAG accuracy by adding context to chunks before embedding with prompt caching. | RAG & Retrieval | Anthropic | Sep 2024 |
Finetuning Claude 3 Haiku on BedrockStep-by-step guide to finetuning Claude 3 Haiku on Amazon Bedrock for custom tasks. | Fine-Tuning | David Hershey | Aug 2024 |
Generate synthetic test data for your prompt templateGenerate synthetic test cases to evaluate and improve your Claude prompt templates effectively. | Evals | Anthropic | Aug 2024 |
Prompt caching through the Claude APICache and reuse prompt context for cost savings and faster responses with detailed instructions. | Responses | Alex Albert | Aug 2024 |
Summarization with ClaudeComprehensive guide to summarizing legal documents with evaluation and advanced techniques. | RAG & RetrievalResponses | Alexander Bricken | Aug 2024 |
Retrieval augmented generationBuild and optimize RAG systems with Claude using summary indexing and reranking techniques. | RAG & Retrieval | Anthropic | Jul 2024 |
Classification with ClaudeBuild classification systems with Claude using RAG and chain-of-thought for insurance tickets. | RAG & Retrieval | Garvan Doyle | May 2024 |
Tool choiceControl how Claude selects tools using tool_choice parameter for forced or auto selection. | Tools | Alex Albert | May 2024 |
Using vision with toolsCombine Claude's vision with tools to extract structured data from images like nutrition labels. | MultimodalTools | Alex Albert | May 2024 |
Sampling responses from Claude beyond the max tokens limitGenerate longer responses beyond max_tokens limit using prefill technique with message continuation. | Responses | Anthropic | May 2024 |
Best practices for using vision with ClaudeTips and techniques for optimal image processing performance with Claude's vision capabilities. | Multimodal | Alex Albert | May 2024 |
Note-saving tool with Pydantic and Anthropic tool useCreate validated tools using Pydantic models for type-safe Claude tool use interactions. | Tools | Alex Albert | Apr 2024 |
Transcribe an audio file with Deepgram & use Anthropic to prepare interview questions!Transcribe audio with Deepgram and generate interview questions using Claude for preparation. | IntegrationsMultimodal | john-vajda | Apr 2024 |
Using the Wolfram Alpha LLM API as a tool with ClaudeIntegrate Wolfram Alpha LLM API as Claude tool for computational queries and answers. | IntegrationsTools | Alex Albert | Apr 2024 |
Using a calculator tool with ClaudeProvide Claude with calculator tool for arithmetic operations and mathematical problem solving. | Tools | Alex Albert | Apr 2024 |
Creating a customer service agent with client-side toolsBuild customer service chatbot with Claude using tools for customer lookup and order management. | ToolsAgent Patterns | Alex Albert | Apr 2024 |
Extracting structured JSON using Claude and tool useExtract structured JSON data from various inputs using Claude's tool use capabilities. | ResponsesTools | Alex Albert | Apr 2024 |
MetapromptPrompt engineering tool that generates starting prompts for your tasks to solve blank-page problem. | Responses | Anthropic | Mar 2024 |
CitationsEnable Claude to provide detailed source citations when answering document-based questions for verification. | ResponsesRAG & Retrieval | Anthropic | Mar 2024 |
Claude RAG agents with LangChain v1Build RAG agents with Claude using LangChain v1's updated agent framework patterns. | IntegrationsRAG & RetrievalAgent Patterns | james-briggs | Mar 2024 |
Summarizing web page content with Claude HaikuFetch and summarize web page content using Claude Haiku via URL extraction. | RAG & Retrieval | Alex Albert | Mar 2024 |
Using Haiku as a sub-agentAnalyze financial reports using Haiku sub-agents for extraction and Opus for synthesis. | Agent Patterns | Alex Albert | Mar 2024 |
Multi-modalUse LlamaIndex's Anthropic MultiModal LLM abstraction for image understanding and reasoning. | IntegrationsMultimodal | Ravi Theja | Mar 2024 |
How to build a RAG system using Claude and MongoDBBuild chatbot RAG system with Claude and MongoDB using tech news as knowledge base. | IntegrationsRAG & Retrieval | Richmond Alake | Mar 2024 |
Building evalsBuild robust evaluation systems to measure and improve Claude's performance on key metrics. | Evals | Alex Albert | Mar 2024 |
Building a moderation filter with ClaudeBuild customizable content moderation filters by defining rules and categories in prompts. | Responses | Alex Albert | Mar 2024 |
Prompting Claude for "JSON mode"Get reliable JSON output from Claude using effective prompting techniques without constrained sampling. | Responses | Alex Albert | Mar 2024 |
How to make SQL queries with ClaudeGenerate SQL queries from natural language questions using Claude with database schema context. | RAG & Retrieval | Alex Albert | Mar 2024 |
Getting started - how to pass images into ClaudeTutorial on passing images to the Claude API for vision-based text analysis. | Multimodal | Alex Albert | Mar 2024 |
How to transcribe documents with ClaudeExtract and structure unstructured text from images and PDFs using Claude's vision. | Multimodal | Alex Albert | Mar 2024 |
Working with charts, graphs, and slide decksExtract insights from charts, graphs, and presentations using Claude's vision analysis capabilities. | Multimodal | Alex Albert | Mar 2024 |
Multi-document agentsBuild RAG for large document collections using DocumentAgents with ReAct Agent pattern. | IntegrationsRAG & RetrievalAgent Patterns | Ravi Theja | Mar 2024 |
ReAct agentCreate ReAct agents with LlamaIndex for tool-based reasoning and action workflows. | IntegrationsAgent PatternsTools | Ravi Theja | Mar 2024 |
RAG pipeline with LlamaIndexBuild basic RAG pipeline with LlamaIndex for document retrieval and question answering. | IntegrationsRAG & Retrieval | Ravi Theja | Mar 2024 |
RouterQuery engineRoute queries to different indices using LlamaIndex RouterQueryEngine for multi-document search. | IntegrationsRAG & Retrieval | Ravi Theja | Mar 2024 |
SubQuestionQueryEngineDecompose complex queries into sub-questions across multiple documents using LlamaIndex engine. | IntegrationsRAG & Retrieval | Ravi Theja | Mar 2024 |
Retrieval-augmented generation using PineconeConnect Claude with Pinecone vector database for retrieval-augmented generation and semantic search. | IntegrationsRAG & Retrieval | Alex Albert | Feb 2024 |
"Uploading" PDFs to Claude via the APIProcess and summarize PDF documents using Claude API with text extraction and encoding. | RAG & Retrieval | Anthropic | Aug 2023 |